## Contributing to documentation

The documentation for this SDK lives at [platform.claude.com/docs/en/api/sdks/java](https://platform.claude.com/docs/en/api/sdks/java). To suggest changes, open an issue.

## Setting up the environment

This repository uses Gradle as its build tool.

To set up the repository, run:

```sh
$ ./gradlew build
```

This will install all the required dependencies and build the project.

## Modifying/Adding code

Most of the SDK is generated code. Modifications to code will be persisted between generations, but may
result in merge conflicts between manual patches and changes from the generator. The generator will never
modify the contents of the `anthropic-java-example/` directory.

## Adding and running examples

All files in the `anthropic-java-example/` directory are not modified by the generator and can be freely edited or added to.

```sh
# Run an example
$ ./gradlew :anthropic-java-example:run
```

## Running tests

Most tests run against a mock server generated from the OpenAPI spec. `./scripts/test` starts
one for you and shuts it down when it finishes, so usually there is nothing to set up:

```sh
$ ./scripts/test
```

The spec URL is read from `.stats.yml`, so no path is needed.

To keep a server running across several test runs, start it yourself first — `./scripts/test`
will detect it and reuse it:

```sh
$ ./scripts/mock --daemon   # background, on 127.0.0.1:4010
$ ./scripts/mock            # or in the foreground
```

To run against something other than the mock server, set `TEST_API_BASE_URL`.

Without a mock server the suite does not merely fail — a large number of tests never run at all,
so a green result is not meaningful. Check that the count looks complete.

The `anthropic-java-ecosystem-test` module verifies that the SDK still works for downstream
consumers: it runs ProGuard/R8 shrinking checks, executes a Java consumer on a real Java 8 runtime,
and compiles and runs a Kotlin consumer with the Kotlin 1.8.20 compiler. The Java 8 and Kotlin
checks select a JDK 8 via Gradle toolchains. Locally these checks are skipped if no JDK 8 is
installed, so `./gradlew test` still works without one; install any JDK 8 (for example, Temurin 8)
to run them locally. CI always provisions a JDK 8 and fails if it is missing, so the checks can
never be silently skipped there.

## Dependency lockfiles

Every module (and `buildSrc`) pins its resolved dependency graph to a checked-in `gradle.lockfile`.
Locking runs in strict mode, so the build fails if a configuration is resolved without matching
lock state — for example, after adding a dependency or bumping a version in
`gradle/libs.versions.toml`.

To regenerate the lockfiles after changing dependencies:

```sh
$ ./scripts/lock
```

Commit the updated `gradle.lockfile`s alongside the dependency change.

## Linting and formatting

This repository uses [ktfmt](https://github.com/facebook/ktfmt) for Kotlin formatting, [palantir-java-format](https://github.com/palantir/palantir-java-format) for Java formatting, and [detekt](https://detekt.dev) for static analysis. The detekt configuration is an allowlist at [`config/detekt/detekt.yml`](config/detekt/detekt.yml) plus custom Java-interop rules in [`anthropic-java-detekt-rules`](anthropic-java-detekt-rules); pre-existing findings are baselined per module under `config/detekt/`.

To lint:

```sh
$ ./scripts/lint
```

To format:

```sh
$ ./scripts/format
```

## Publishing and releases

Changes made to this repository via the automated release PR pipeline should publish to Maven Central automatically. If
the changes aren't made through the automated pipeline, you may want to make releases manually.

## License

By contributing to this repository, you agree that your contributions are licensed under the Apache License, Version 2.0 (see [LICENSE](LICENSE)).
