# Migration guide

To upgrade to version 3 of the SDK, follow the [migration guide](https://platform.claude.com/docs/en/api/migration-2026-10-21#java) in the Claude API docs.
