# Anthropic SDK for Java

[![Maven Central](https://img.shields.io/maven-central/v/com.anthropic/anthropic-java)](https://central.sonatype.com/artifact/com.anthropic/anthropic-java)

The Anthropic SDK for Java provides access to the [Claude API](https://docs.anthropic.com/en/api/) from Java applications.

## Documentation

Full documentation is available at **[platform.claude.com/docs/en/api/sdks/java](https://platform.claude.com/docs/en/api/sdks/java)**.

## Installation

<!-- x-release-please-start-version -->

### Gradle

```kotlin
implementation("com.anthropic:anthropic-java:3.27.0")
```

### Maven

```xml
<dependency>
  <groupId>com.anthropic</groupId>
  <artifactId>anthropic-java</artifactId>
  <version>3.27.0</version>
</dependency>
```

<!-- x-release-please-end -->

## Getting started

```java
import com.anthropic.client.AnthropicClient;
import com.anthropic.client.okhttp.AnthropicOkHttpClient;
import com.anthropic.models.messages.Message;
import com.anthropic.models.messages.MessageCreateParams;
import com.anthropic.models.messages.Model;

// Configures using the `ANTHROPIC_API_KEY` environment variable
AnthropicClient client = AnthropicOkHttpClient.fromEnv();

MessageCreateParams params = MessageCreateParams.builder()
    .maxTokens(1024L)
    .addUserMessage("Hello, Claude")
    .model(Model.CLAUDE_OPUS_5_6)
    .build();
Message message = client.messages().create(params);
```

## Requirements

Java 8+

## Contributing

See [CONTRIBUTING.md](./CONTRIBUTING.md).

## License

This project is licensed under the Apache License, Version 2.0. See the [LICENSE](LICENSE) file for details. Versions released before the change from the MIT License, and third-party contributions merged before it, remain under the MIT License. See [LICENSE-MIT](LICENSE-MIT).
