# Review instructions

## Report these as Important, as well as functional bugs

- A violation of this repository's `CLAUDE.md`. Quote the rule
- A new public name, parameter or option that the PR description does not list
- A new hand-written public name, parameter or option with a word in the wrong
  case, unless it overrides or implements an existing one, or is the same option
  on another client. In PascalCase and camelCase:
  - An initialism must be written like a word (`ApiKey`, `AwsClient`, `UserId`)
  - A product name that isn't an initialism must keep its capitals (`GitLab`)
- A behavior change that still applies with the PR's feature switched off
- A client-side copy of validation that the API does
- A new runtime check of an API response, including a model's tool input, or a
  new runtime type check of input the caller's types cover, even in a language
  that doesn't enforce them, where the code could go on without it. A clearer
  error for a value that would fail anyway isn't a reason, and neither is being
  more idiomatic or more robust. This rule doesn't cover a null check on an
  optional value, a value that decides a security or permission question, a tool
  runner parsing a model's tool input into the tool's declared type, or reading
  into an error body that may not be an object, where that read would otherwise
  throw, though the fields it reads still pass through as-is
- Code that validates, reorders, defaults or drops part of a request the caller
  built
- Code that fails on an enum member, union variant or field this version does
  not know
- A fix made to one copy of logic that exists more than once
- A behavior change with no test that fails before it and passes after
- A hand-written list of fields, variants or names that generated code also
  carries, where a missed member would cause a bug, with no tripwire test
- A comment that restates the code, or that runs past three lines on a symbol
  that is not public

## Don't report these

- A missing runtime check of an API response, a missing runtime type check of
  input the caller's types cover, or missing client-side validation. Don't
  suggest one as an idiom or for robustness. The exceptions are a value that
  decides a security or permission question, and reading into an error body that
  may not be an object, where that read would otherwise throw, though the fields
  it reads still pass through as-is
- What an application can do to its own process, credentials or telemetry

## This repository's own rules

The generator writes the rest of this file. Rules for reviewing this
repository's hand-written code go in this section, and a change anywhere else in
the file belongs in the generator.

### Report these as Important, as well as functional bugs

- An `HttpResponse` that a client, backend or interceptor neither returns nor
  closes on a path that retries or throws
- A request or response body that code reads and then also sends or returns,
  with no `buffered()` first
- A public function that derives a JSON schema from a `Class` and has no
  `JsonSchemaLocalValidation` parameter, or has one that is not the last
  parameter or does not default to `JsonSchemaLocalValidation.YES`
- A new entry in `config/detekt/baseline-*.xml` for code the diff adds
- A field read by name out of a `JsonValue` (through `_json()`, `asObject()` or
  `JsonValue.from(model)`) when a generated accessor returns it

### Don't report these

- A test that uses `@Isolated` where `CLAUDE.md`'s Tests section asks for a
  `@ResourceLock`
- A warning on `System.err` that does not check the log level
- A helper that uses the default `jsonMapper()`, not the client's `jsonMapper`
  option
